The AI investment firm

This guide is for investment and trading firms: hedge funds, systematic managers, market makers, digital-asset firms, private equity and private credit firms, venture capital firms, wealth managers, and financial advisors. The firms furthest along on the AI adoption curve have moved from piloting AI at the edges of their processes to rebuilding their operating model: how the work is divided, who does it, and how it is controlled.

When Claude takes the first pass on routine, time-consuming work like updating models after earnings or reconciling positions and cash, people can spend more of their time on decisions that determine returns and on carrying them out. Getting there is a people and process change as much as a technology change. Employees can take on work they used to delegate or never had time for. Firms add roles they didn't need before, such as embedded AI engineers who sit with the investment teams and build agents for the work analysts want to hand off, and owners for the skills Claude follows and the evals that test its work

In this guide, we draw from our work with buy-side firms to outline best practices for AI adoption, and the work Claude takes on for each team.

49 min read